Claude both gives and receives reviews. It reviews incoming PRs against the organization's policies and addresses review comments on its own PRs. This allows engineers to focus on behavior in their PR review, which boils down to judging intent and risk.
What changes
| Traditional | AI-native |
|---|---|
| Review capacity is planned around human output. A PR waits for a reviewer to read all of it, review quality varies with the reviewer's load, and the author chases while the backlog grows. | All PRs get an identical set of review passes, with findings ranked by severity. Human attention moves up a level, to whether the change does what the plan intended and whether the risk is acceptable. |
Getting started
- Prerequisites: An updated
CLAUDE.mdfile from Stage 3: Build, skills, if the review passes are to enforce written policies, and defined subagents. - Infrastructure: A repo with the Claude integration installed, either the managed Code Review(opens in new tab) service enabled by an Owner of your Claude organization or the claude-code-action running in your own CI, with model calls through Amazon Bedrock, Google Cloud's Vertex AI, or Microsoft Foundry where needed (the CI/CD play covers the deployment options). You also need branch protection that requires a code owner's approval, as Governance considerations explains.
How to execute it
- The managed Code Review service is the fastest start. An Owner of your Claude organization enables it and selects repositories. Run the review in your own CI with the claude-code-action when you need control of the pipeline or want API calls routed through your own cloud agreement (the CI/CD play covers that plumbing).
- The tech lead writes the review policy as
REVIEW.mdat the repo root, divided into the passes the organization cares about: bugs and logical errors; security and vulnerabilities; compliance against the spec (spec.mdfrom the requirements play), the implementation plan (plan.mdfrom the plan mode play), and design principles.REVIEW.mdalso defines what counts as Important as opposed to a Nit, and what to skip. - The tech lead sets the human threshold. Findings do not approve or block a PR on their own, and branch protection still requires approval from a code owner. A platform engineer who wants to gate merges on findings can read the severity counts that the check run publishes as a machine-readable tally.
- When a reviewer or the author tags
@claudeon a review comment, Claude addresses the comment and pushes the fix. The PR thread records both the request and the change. This fix loop runs through the claude-code-action. In the managed service, commenting@claude reviewrequests a fresh review instead. For PRs Claude opened, go further and let Claude babysit the PR to merge. Teams wrap the loop in a custom slash command that sweeps the unresolved review comments and failing checks on the PR, addresses them, and pushes the fixes, until the PR is green and waiting only on code owner approval. - Review findings feed back into
CLAUDE.md. When a review flags a mistake for the second time, the correction goes intoCLAUDE.mdas part of that review, and because review readsCLAUDE.md, the mistake is caught from the next PR onwards. Review also flags when a change has madeCLAUDE.mdoutdated. - Once a month the tech lead tunes the setup by rating findings so the reviewer improves and by capping Nit volume in
REVIEW.md. Generated paths and anything CI already enforces are excluded.
What it looks like
REVIEW.md:
# Review instructions
## Passes
Run three passes and tag each finding with its pass:
- Bugs: logic errors, broken edge cases, subtle regressions
- Security: injection risks, authentication gaps, PII in logs
- Compliance: the change matches spec.md, plan.md and our design principles
## What Important means here
Reserve Important for findings that would break behavior, leak data
or breach a policy. Style and naming are nits.
## Cap the nits
Report at most five nits per review; summarize the rest as a count.
## Do not report
Generated files under src/gen/ and anything CI already enforces.This example is what the check run lists for a pull request that adds a claim status panel to an insurer's customer portal, where claims-core is the older internal system behind the portal's backend:
| Severity | File:Line | Issue |
|---|---|---|
| Important | portal/src/claims/StatusPanel.tsx:22 | Compliance: the panel fetches on every render. plan.md says it must cache, because claims-core allows 50 requests a second |
| Important | claims-api/routes/status.py:31 | Security: the error path logs the whole claims-core response, which includes policy_holder_name |
| Nit | claims-api/tests/test_status.py:8 | Bugs: no test covers a paid claim with no expected date |
The first finding exists only because the compliance pass reads the committed plan.md, which a reviewer looking at the diff alone would not have open.
Governance considerations
Separation of duties holds only if branch protection requires a person's approval. A plain count of required approvals isn't enough, because GitHub can count a bot's approving review toward it. So require review from code owners(opens in new tab), give every path an owner, and make sure those owners are people. Also dismiss approvals when new commits are pushed, turn off bypass, and keep code owners' credentials away from agents. With those in place, approval comes from a human, informed by the findings. The review policy in REVIEW.md is applied to all PRs, and findings, fixes, ratings, and approvals are logged in the PR history, so the PR is the audit record.
How to measure it
- Leading indicator: Time to first review, which should fall to minutes, and the share of review comments resolved without a human touching the branch, with data stored directly on Git.
- Lagging indicator: Defects and vulnerabilities caught before merge set against those escaping to production, from the PR history and the incident tracker.