Loading

The intent.md, which kicks off the software development process, can enter through different routes. A person has an idea, a ticket is filed, or an incident is surfaced via an alert (see Stage 6: Maintain).

When a person has an idea, they brainstorm with Claude and produce a Markdown proto-spec. In the traditional SDLC, the same person must then convince a member of the product team to write the idea up with them or on their behalf.

The proto-spec generated by Claude is human readable, version controlled, and immediately consumable by the next stage. The proto-spec is saved as an intent.md.

Regardless of whether the intent originates from an event trigger or a person, the same steps apply: the product owner reviews and corrects the agent-written intent.md before it is committed.

What changes

TraditionalAI-native
An idea passes through backlog entries, user stories, story points, and refinement meetings before anyone can act on it. Ownership transfers at each handoff, so what reaches engineering is several steps removed from what the originator meant.The originator brainstorms with Claude and writes the result down as intent.md, a proto-spec in the originator's own terms. The artifact contains what is wanted, why, and under which constraints. Repeat processes are encoded via skills.

Getting started

  • Prerequisites: None.
  • Infrastructure: Claude access for people who are not engineers (claude.ai or Cowork); an agreed intent.md template; a shared, version-controlled home for intent that the product owner watches. For a single product the simplest home is an intent/ folder in the product repo. This setup keeps the artifact chain next to the code derived from it. A dedicated intent repo is only worth the overhead when intent spans many repositories, and in a monorepo it is a directory. The Legacy systems section in Stage 3: Build covers how this home relates to a Jira or requirements tool that already holds the record.

Setting this up is a one-time task for the platform or engineering team. A technical team member needs to stand up the intent home and decide who can write to it, since many contributors will come from across the organization.

Once the repository exists, contributors without Git experience don't need to use Git directly. Instead a connector to the version-control system (e.g., GitHub) lets Claude commit Markdown files on their behalf from claude.ai or Cowork.

How to execute it

  1. The originator describes the problem to Claude in their own words. The originator may describe what they cannot do today, who is affected by the idea, what better looks like, or what is out of scope. No formal language is required.
  2. Brainstorm until the idea is concrete. Claude asks the questions an analyst would ask: scope, users, constraints, and what success looks like.
  3. Ask Claude to write the result as intent.md using the organization's template, which can be encoded as a skill set up by a technical team member and signed off by a lead. This can cover the problem, proposed outcome, affected users and systems, constraints, and open questions.
  4. The originator corrects anything Claude misunderstood.
  5. Commit intent.md to the shared home. Author and timestamp join the record, and the product owner picks the idea up from there.

What it looks like

intent.md:

markdown
# Intent: claims status self-service
Author: J. Ortiz (claims operations). Status: draft.
## Problem
Customers phone the contact center to ask where their claim is.
Handlers spend roughly a third of call time on status-only queries.
## Proposed outcome
Customers see claim status, next step and expected date in the portal.
## Affected users and systems
Claims handlers, portal team, claims-core API.
## Constraints
No new PII in the portal session. Existing authentication only.
## Open questions
Do third-party loss adjusters need access too?

Governance considerations

The evidence is the committed intent.md, which lists the author, the timestamp, and the full revision history. It's logged in the Git history of the intent home. The product owner approves, and the accept or reject decision that sends the intent into Stage 2: Design is recorded as the merge or the closing review.

How to measure it

  • Leading indicator: Time from first conversation to a committed intent.md, read from Git history on the intent home, which records author and timestamp. The expectation is for this to fall from a multi-week elicitation and refinement cycle to hours.
  • Lagging indicator: The survival rate, or the share of intent.md files that the product owner accepts into Stage 2: Design rather than closes. The accept or reject decision is recorded as the merge of the artifact or the closed review. Additionally, count the changes to intent.md made after the first spec.md commit for the same change.