Loading

CI/CD integration and deployment

Lesson 126 min

Run Claude Code non-interactively inside the CI/CD pipeline, sandbox the execution so long-running agents run safely, expose deployment through MCP integrations, and rehearse the rollback paths before the agent ever needs them.

What changes

TraditionalAI-native
Pipelines run deterministic scripts, and anything that needs judgment waits for a human: for example, triaging the flaky test, writing the changelog, or working out why the build broke. Deployment and rollback are runbooks a human follows under pressure.Claude runs non-interactively inside the pipeline for the judgment steps, in a sandbox with scoped credentials. Deployment tooling is exposed to the agent through MCP, so the workflow that wrote and tested the change can also ship it and roll it back, inside gates the organization defines per environment.

Getting started

  • Prerequisites: AI in the PR review loop and hooks as approval gates, because the gates must exist before automation accelerates anything through them.
  • Infrastructure: A CI platform with the claude-code-action installed, or any runner that can call claude -p; model access through the API, or Amazon Bedrock, Microsoft Foundry, or Vertex AI where traffic must stay on the organization's cloud agreement; MCP servers for the deployment targets; a sandbox profile for agent jobs with no standing production credentials.

How to execute it

  1. The platform engineer starts with read-only judgment steps. Use claude -p in a pipeline job to triage a failed build, summarize a flaky test, or draft the changelog.
  2. Add write steps behind the existing gates for jobs like fixing lint, updating generated docs, or addressing review comments via the @claude mentions. Anything the agent writes arrives as a PR through branch protection, and the agent has no route to push to main.
  3. Execution is sandboxed. Agent jobs run in containers under a network policy with short-lived scoped tokens, and hold no production credentials by default.
  4. Expose deployment through MCP. Deploy, status, and rollback become tools, scoped per environment, so the agent's deployment powers are an allowlist rather than a shell script with credentials.
  5. Tier the autonomy by environment. In development, the agent deploys freely. In production, the agent prepares the release and the release manager authorizes it, and a hook enforces the production gate. Staging sits somewhere in the middle.
  6. Rollback should be the most rehearsed path in the pipeline, a single command that the agent can run and that is exercised regularly in staging. The closing the loop play (Stage 6: Maintain) calls this rollback when a control band is breached, so it has to be proven in advance.

What it looks like

Pipeline step:

yaml
- name: Triage failed build
  if: failure()
  run: >
    claude -p "Read the build log at out/build.log. Identify the most
    likely cause, say whether the failure looks flaky or real, and write a
    three-line summary for the PR thread." >> triage.md

The rest of this example is an insurer's customer portal, with deployment exposed as tools and one MCP server per environment. A rule that allows an MCP tool names the server and the tool, not the tool's arguments. So a separate server per environment is what lets an allowlist tell staging from production. The servers are set up in the project's .mcp.json:

json
{
  "mcpServers": {
    "deploy-dev": {
      "type": "http",
      "url": "https://deploy.example.com/mcp/dev",
      "headers": { "Authorization": "Bearer ${DEPLOY_DEV_TOKEN}" },
      "timeout": 600000
    },
    "deploy-staging": {
      "type": "http",
      "url": "https://deploy.example.com/mcp/staging",
      "headers": { "Authorization": "Bearer ${DEPLOY_STAGING_TOKEN}" },
      "timeout": 600000
    },
    "deploy-prod": {
      "type": "http",
      "url": "https://deploy.example.com/mcp/prod",
      "headers": { "Authorization": "Bearer ${DEPLOY_PROD_TOKEN}" },
      "timeout": 600000
    }
  }
}

Every server offers the same three tools:

ToolInputReturns
releaseversion, and in production a ticketThe release ID, once the rollout finishes
statusNoneWaits until five minutes after the last release, then returns each endpoint's 5xx rate over that time
rollbackNoneThe version that is live again

By default, Claude Code gives an HTTP server 60 seconds to start responding. Because status waits up to five minutes, each server has a timeout of ten minutes, written in milliseconds. The timeout also limits release and rollback, so raise it if either can take longer.

The staging job runs on a push to main and pre-approves the staging server's three tools and no others. It holds the staging token only, so the other two servers get no valid token and refuse the job. This is the pipeline step for the staging job:

yaml
- name: Release to staging and roll back if it is unhealthy
  env:
    ANTHROPIC_API_KEY: ${{ secrets.ANTHROPIC_API_KEY }}
    DEPLOY_STAGING_TOKEN: ${{ secrets.DEPLOY_STAGING_TOKEN }}   # no other environment's token
  run: >
    claude -p "Release version ${{ github.sha }} of the claims portal to staging,
    then call status. If the 5xx rate on any endpoint is over 1%, roll back.
    Finish with three lines for the release notes: what you released, what status
    reported, and whether you rolled back."
    --allowedTools "mcp__deploy-staging__release,mcp__deploy-staging__status,mcp__deploy-staging__rollback"
    --permission-mode dontAsk >> release-notes.md

In dontAsk mode Claude Code denies any call that would otherwise prompt, so a deployment tool off the list is refused and the job never waits for an answer.

One PreToolUse hook on the release tools decides per environment. It is written out in the hooks as approval gates play, and it gives three tiers:

EnvironmentTools on the allowlistWhat happens to releaseWho approves
Devrelease, status, rollbackThe hook allows itNobody
Stagingrelease, status, rollbackThe hook asks, or allows it from the pipeline on mainThe engineer, or the approved merge
Productionstatus, rollbackDenied unless the hook allows itThe release manager, through the change ticket

In production, dontAsk mode still runs a call that a PreToolUse hook approves, so with release off the allowlist the hook's allow is the only way through. Production therefore fails closed, because a release is denied if the hook fails to run. rollback stays on the allowlist because it is a runbook approved in advance.

If the runner carries managed settings with allowManagedHooksOnly, the hook has to be defined in the managed settings, and with allowManagedMcpServersOnly the servers have to be on the managed allowlist. With allowManagedPermissionRulesOnly, Claude Code ignores --allowedTools, so the tools the job needs have to be allowed in the managed settings.

Governance considerations

The governing principle is that the agent may act up to the production gate and cannot pass it. The controls below enforce this principle.

  • Branch protection turns anything the agent writes into a PR, with no direct path to main.
  • The production deploy hook blocks the release until a named release manager authorizes it. Each non-interactive run acts under the agent's own identity, so the pipeline log separates what the agent did from what the engineer who triggered it did.
  • Per-environment permission tiers set how much the agent may do on the way to the gate.

How to measure it

  • Leading indicator: The share of pipeline failures triaged without paging a human, taken from the CI/CD pipeline logs.
  • Lagging indicator: DevOps Research and Assessment (DORA) measures, which the CI system and deployment tooling already emit.