Loading

CLAUDE.md gives Claude the context a new joiner would need, covering conventions, commands, architecture, and the mistakes the team sees most often. Knowledge that used to sit in people's heads and on wikis becomes a file the agent reads at the start of every session, maintained by the whole team and iterated on whenever a mistake is made.

Getting started

  • Prerequisites: None.
  • Infrastructure: A repo, Claude Code installed, and one engineer who knows the codebase well.

How to execute it

  1. Run /init in the repo. Claude generates a starting CLAUDE.md from what it finds.
  2. Cut the generated file down to what a new joiner would need on day one. Keep the build, test, and lint commands, the conventions that matter, and the things Claude keeps getting wrong.
  3. Check CLAUDE.md into Git at the repo root so the whole team shares one version and changes are reviewed like code.
  4. A working rule helps here. When Claude makes a mistake twice, the correction goes into CLAUDE.md.
  5. Keep it under a page, because Claude reads all of it at the start of a session and anything stale is taking up context for no benefit.

What it looks like

This CLAUDE.md belongs to the repo for an insurer's customer portal. The older internal system that holds the claims is claims-core, and intent/ keeps the planning files for each change.

CLAUDE.md:

markdown
# Claims portal
## Commands
- Build: make build
- Test: make test (unit), make itest (integration, needs docker)
- Lint: make lint (runs in CI; fix before pushing)
- Run: make run (portal on :3000, claims-api on :8000)
## Conventions
- claims-api is Python 3.12 and FastAPI. portal is TypeScript and React.
- Every endpoint needs a test in claims-api/tests.
- Dates cross the API as ISO 8601, never as formatted text.
## Architecture
- portal/ is the customer site, claims-api/ is its backend, and
  intent/ holds the intent.md, spec.md and plan.md for each change.
- Only claims-api talks to claims-core. The portal never calls it.
- claims-core allows 50 requests a second. Cache reads; never poll it.
## Things Claude gets wrong
- Do not log request or response bodies in claims-api; they can hold PII.
- Do not bump dependency versions; the platform team owns them.

Governance considerations

CLAUDE.md is version controlled, so the instructions the agent works to are reviewable and auditable. Team conventions are applied through the file, changes to it are logged in Git history, and code owners approve those changes in PR review.

How to measure it

  • Leading indicator: How often Claude repeats a mistake CLAUDE.md should have caught. The corrections or changes to the CLAUDE.md should be tracked within the Git history.
  • Lagging indicator: Time to first merged PR for a new member of the team from PR history.