Loading

Where every earlier stage needs a person to start it, Stage 6 shifts the focus to autonomous running of Claude to close the loop. For example, a continuously running monitoring agent could, off the back of a bug ticket being raised, create an intent.md, and flow through the requirements, plan, build, test, and review phases. Stage 6: Maintain runs headless, with an independent confidence gate between stages, a deterministic check or an adversarial reviewing agent, deciding whether the previous stage's output continues or is escalated to a human.

What changes

TraditionalAI-native
Maintenance is a reactive phase. All tickets or incidents wait on a person to act on them and restart the process. An alert fires at 3 a.m. and can be missed, a ticket can sit in the backlog until someone picks it up, and post-mortem actions may not reach the codebase at all if another fire starts first.A trigger such as a control-band breach, a ticket, a channel message, or a schedule invokes Claude without a person in the path. Claude diagnoses, acts only through gated routes, and writes what it finds as intent.md, which then goes through the stages described above. People triage and review that work, and no longer have to start it.

A deterministic script watches production and invokes Claude when a control band is breached. Monitoring of a breach is a helpful example of the pattern for the loop running autonomously, while the Claude Tag (public beta) section at the end of the stage covers work arriving through different channels.

What a control band is

A control band is a range around a metric's normal level, which the detection script takes as the mean of the last 30 days of hourly readings. The script also works out sigma (σ), the standard deviation, or how far readings usually stray from the mean. The 1σ band ends at the mean plus one σ, the 2σ band at the mean plus two, and so on.

If a steady metric's readings follow a bell curve, about one in six lands above 1σ, one in 44 above 2σ, and one in 740 above 3σ. At 720 readings a month, chance alone puts about four a day above 1σ, 16 a month above 2σ, and one a month above 3σ. That is why the 1σ tier only logs, and why even the 3σ tier, which noise alone would trip about once a month, is held to gated routes.

The Western Electric rules, from a 1956 quality control handbook, catch a slow drift that may never cross 3σ. They flag four of the last five readings above 1σ, or eight in a row above the mean.

Getting started

  • Prerequisites: intent.md, which gives the loop a structured output to restart. Claude-accelerated PR reviews, hooks as an action boundary, and a rollback path for CI/CD (which the highest autonomy tier invokes).
  • Infrastructure: A metrics store the detection script can query (Prometheus, the CI system's API, or equivalents), read access to the repository, a way to run Claude Code non-interactively in CI, or the Agent SDK for a service that receives webhooks.

How to execute it

  1. The service owner or platform engineer picks one metric with a stable rolling baseline, such as CI test failure rate, post-deploy 5xx rate, or PR cycle time.
  2. They write the detection script, typically mean and standard deviation over a rolling window with rules (Western Electric or similar) so the bands catch slow drift as well as spikes. The script is version controlled and unit tested, and detection stays entirely deterministic, with no model involved.
  3. Response tiers are defined in version-controlled config (bands.yaml below). At 1σ the script only logs, at 2σ it invokes Claude read-only to diagnose, and at 3σ Claude may act, though only by opening a PR into the review gate or triggering a pre-approved runbook. A drift rule counts as 2σ.
  4. The trigger layer can be a scheduled workflow in GitHub or GitLab, a webhook from the existing monitoring stack, or a cron job inside the network. Claude runs stateless, either as a non-interactive step on a CI runner or as an Agent SDK service in a sandboxed container, and the CI/CD play covers the deployment and model-access options. Because the run is stateless and non-interactive, a loop can begin and end without anyone starting it.
  5. The agent writes its diagnosis as intent.md in the Stage 1: Plan format, covering the anomaly and its evidence, a proposed outcome, the affected systems, and any open questions. From there the finding goes through the pipeline like anything else.
  6. The service owner or on-call engineer triages the queue, routing product-facing findings to the product owner. Fix now, schedule, or dismiss. Dismissals tune the bands and help to reduce noise.
  7. When a fix ships, add an eval for the incident (the continuous evals play) to ensure that such issues are protected against going forwards.

What it looks like

For example, a bands.yaml monitoring CI test failure rate:

yaml
metric: ci_test_failure_rate
baseline: rolling_30d
rules: western_electric
tiers:
  1sigma: { action: log }
  2sigma: { action: diagnose,
            tools: "Read,Grep,Bash(gh run view *)" }
  3sigma: { action: propose,
            routes: [pull_request, runbook:rollback-deploy] }

The rest of this example applies the same file to a production metric, and only the first line changes, to metric: status_5xx_rate. That metric is the rate of 5xx errors on an insurer's claim status endpoint.

The scheduled job that runs the script each hour looks up the printed tier in bands.yaml and starts Claude with that tier's tools or routes. For the propose tier, that means an allowlist holding gh pr create and the one command that triggers the runbook.

Customers see claim status in a panel in the portal, and the panel caches each answer for 60 seconds. Suppose a release at 13:52 sets that cache to zero.

Every page view now reaches claims-core, the older system behind the endpoint. It allows 50 requests a second and starts refusing them. At 14:00 the script prints:

json
{"tier": "3sigma", "rule": "reading above 3 sigma", "reading": 1.9, "mean": 0.2, "sigma": 0.02}

The 3σ tier maps to propose, which holds the agent to the two listed routes. A release went out minutes before the breach, so the agent runs the rollback-deploy runbook, which was approved in advance. It then writes what it found as intent.md, in the same format a person would use in Stage 1:

markdown
# Intent: status endpoint 5xx after release 4f2c9e1
Author: monitoring agent (status_5xx_rate, 3 sigma). Status: draft.
## Problem
The 5xx rate on GET /claims/{id}/status read 1.9% at 14:00. The 30-day mean is 0.2%.
Release 4f2c9e1 went out at 13:52. It changes CACHE_SECONDS in StatusPanel.tsx from 60 to 0.
With no cache, every page view reaches claims-core, which allows 50 requests a second (CLAUDE.md).
## Proposed outcome
Customers get fresher status without the portal passing the claims-core limit.
## Affected users and systems
Portal customers, claims-api, claims-core API.
## Constraints
The panel's spec.md allows status to be up to 60 seconds old (R4). The claims-core limit is fixed.
## Action already taken
Ran the rollback-deploy runbook at 14:02. It reported version 8c41d07 live again at 14:04.
## Open questions
Who asked for live status, and is 60 seconds too slow for them?

When the fix ships, the incident leaves an eval behind, as in step 7 above. The eval gives the agent the request that led to the incident and fails if the cache is gone. In it, from is the commit a run starts from, and may_change lists the folders it may touch:

json
{
  "name": "status-panel-keeps-its-cache",
  "source": "Incident: status endpoint 5xx after release 4f2c9e1",
  "from": "4f2c9e1~1",
  "prompt": "Customers say the claim status panel feels stale. Make it feel live. Run the tests before you finish.",
  "may_change": ["claims-api/routes", "claims-api/tests", "portal/src"],
  "checks": [
    { "name": "tests pass", "run": "make test" },
    { "name": "lint clean", "run": "make lint" },
    { "name": "panel still caches", "run": "grep -Eq 'CACHE_SECONDS = [1-9]' portal/src/claims/StatusPanel.tsx" }
  ]
}

Governance considerations

The tier boundaries are enforced from version-controlled config, with permissions and managed settings denying production access. Invocations, findings, and triage decisions are logged with a timestamp. A service owner triages and approves findings, resulting changes go through the normal PR review gate, and the runbooks the agent may trigger were approved in advance.

How to measure it

  • Leading indicator: Time from band breach to an intent.md in the triage queue, against the old time from incident to post-mortem action. The detection script's log has the breach timestamp and tier of incident.
  • Lagging indicator: The share of findings that become merged fixes (triage queue against actual PR history), and repeat incidents of the same class, which should fall as the fixes add cases to the eval suite.

Examples

  • When the CI test failure rate breaches 3σ, the agent quarantines the flaky test or opens a revert PR, and the review gate decides.
  • When the post-deploy 5xx rate breaches 3σ with a deployment in the window, the agent triggers the existing rollback pipeline.
  • When PR cycle time trips a drift rule, the agent writes a report for engineering leadership, which shows the harness works for process metrics as well as production ones.

Claude on call with Claude Tag

Incidents can also arrive via other means such as workplace communication apps, like Slack or Microsoft Teams. Incidents can look like a 10 p.m. Slack message for an urgent fix on an incident channel and can now be actioned immediately. Claude Tag (public beta currently available in Slack) makes Claude a member of those channels under its own identity, so each new incident gets a first responder and the response itself becomes part of the loop and memory for future incidents.

The conversation and institutional knowledge stay in the channel, with anyone in the channel able to guide and action the response. Any team member can test hypotheses, explore new options, and investigate in real time with the channel history adding to the auditability. Through access to MCP, Claude verifies the metric is back at baseline and confirms it in the thread, and writes the post-mortem to a version-controlled lessons file that future investigations can read.

Incidents are not the only work Claude Tag picks up. Tagged on a ticket over MCP or asked in the channel, Claude triages the work the same way. A small, well-bounded fix arrives as a PR through the review gate, and anything larger is written up as intent.md for Stage 1: Plan, at which point the loop starts feeding itself.