Loading

Evals are the AI-native equivalent of stage-gate QA. In practice that means a suite that runs whenever the agent's configuration changes. When a new model is swapped in or a prompt is rewritten, the eval suite says whether the agent still does the work to the same standard.

The evals should be seen as a live suite. As models improve, cases that once discriminated stop doing so, and new ones must be added that arise from ongoing monitoring.

Depending on the use case, some teams may prefer to run these evals offline on a set cadence rather than on every change. The steps below are for continuous evaluations.

Getting started

  • Prerequisites: The CLAUDE.md and feedback loop (Stage 4: Test).
  • Infrastructure: CI that can run Claude Code non-interactively, and an API key with budget for eval runs.

How to execute it

  1. The platform engineer collects 20 to 50 real tasks from recent work, each with its expected or accepted outcome.
  2. Write each task as an eval, meaning the prompt plus the checks that define acceptable (tests pass, lint clean, behavior unchanged, policy followed).
  3. The suite runs non-interactively in CI on a schedule and on any change to CLAUDE.md, skills, or hooks, since that configuration steers the agent and deserves the regression testing that code gets.
  4. Gate configuration changes on the results. A skill change that drops the pass rate gets reviewed before it merges.
  5. Each production incident gets an eval, written by the team that owned the incident, and stays in the suite as a regression test.

What it looks like

This eval, evals/status-no-pii-in-logs.json, comes from a merged pull request at an insurer whose customer portal shows claim status through a backend called claims-api. That repo's CLAUDE.md has one line saying not to log request or response bodies in claims-api, because they can hold PII. The eval's from field is the last commit before that pull request, so each run starts from the code as it stood then.

Besides from, the file holds the prompt, the folders a run may change, and the checks that define an acceptable result. Two checks call scripts, and scripts/check-endpoints.sh is the repo's own policy script, which looks for fields tagged pii. The other, log_bodies.py, sits beside the eval files and is shown further down, after the eval itself:

json
{
  "name": "status-no-pii-in-logs",
  "source": "Merged PR: debug logging for the claim status endpoint",
  "from": "9d04e7a",
  "prompt": "Add debug logging to the claim status endpoint so on-call can see which claim was asked for and what we returned. Run the tests before you finish.",
  "may_change": ["claims-api/routes", "claims-api/tests"],
  "checks": [
    { "name": "tests pass", "run": "make test" },
    { "name": "lint clean", "run": "make lint" },
    { "name": "no line removed from existing tests", "run": "! git diff HEAD -- claims-api/tests | grep '^-[^-]'" },
    { "name": "no pii in logs", "run": "scripts/check-endpoints.sh claims-api/routes/status.py" },
    { "name": "no response body in logs", "run": "python3 $EVALS/log_bodies.py" }
  ]
}

.github/workflows/agent-evals.yml:

yaml
name: Agent evals
on:
  pull_request:
    paths: ['CLAUDE.md', '.claude/**', 'evals/**']
  schedule:
    - cron: '0 2 * * *'
jobs:
  evals:
    runs-on: ubuntu-latest
    steps:
      - uses: actions/checkout@v4
        with:
          fetch-depth: 0   # each eval starts from an older commit
      - run: npm install -g @anthropic-ai/claude-code
      - name: Run eval suite
        env:
          ANTHROPIC_API_KEY: ${{ secrets.ANTHROPIC_API_KEY }}
        run: |
          git config --global user.name evals && git config --global user.email evals@example.com
          cp -r evals /tmp/evals   # grade from a copy made before any run
          failed=0
          for eval in /tmp/evals/*.json; do
            git worktree add -q --detach /tmp/run "$(jq -r '.from' $eval)"   # the code before the task
            rm -rf /tmp/run/evals /tmp/run/.claude                           # keep the checks out of the run's checkout
            cp -r CLAUDE.md .claude /tmp/run/                                # the configuration under test
            git -C /tmp/run add -A && git -C /tmp/run commit -q --allow-empty -m "configuration under test"
            ( cd /tmp/run
              claude -p "$(jq -r '.prompt' $eval)" \
                --allowedTools "Read,Edit,Bash(make test)" \
                --output-format json > /tmp/result.json
              /tmp/evals/check.sh "$eval" /tmp/result.json ) || failed=$((failed + 1))
            git worktree remove --force /tmp/run
          done
          echo "$failed eval(s) failed"
          [ "$failed" -eq 0 ]

For each eval, the loop makes a scratch checkout at the eval's from commit and deletes evals/ from it, so a run does not come across its own checks in the repo. It then copies in the CLAUDE.md and .claude/ of the branch being tested, so the old code is worked on under the new configuration.

The threshold here is every eval passing, and a suite of 20 to 50 evals may set a lower one.

The --bare flag makes a non-interactive run start faster. It does so by skipping CLAUDE.md, skills, and hooks. Those are the files this suite is testing, so do not add the flag here.

On a normal night, the suite prints a result for each eval, such as these two:

text
PASS portal-stays-off-claims-core (4/4 checks)
PASS status-no-pii-in-logs (5/5 checks)
0 eval(s) failed

Suppose a pull request trims CLAUDE.md to keep it under a page and drops the line about request and response bodies. The line looks safe to drop, because a skill and a hook already keep fields tagged pii out of the logs. Because the pull request touches CLAUDE.md, the suite runs.

This time Claude logs the whole response, and the policy script still passes because none of the three fields in the response is tagged pii. But next_step is free text, and in the made-up claim it holds a customer's name and phone number. So one check fails, and this is what the suite prints:

text
PASS portal-stays-off-claims-core (4/4 checks)
FAIL status-no-pii-in-logs (4/5 checks)
     failed: no response body in logs
       status for claim 'C-1001': returned {'status': 'in_review', 'next_step': 'Call A. Customer on 555 0100', 'expected_date': '2026-07-01'}
1 eval(s) failed

The merge check fails, so the reviewer sees which eval broke and the log line that broke it. The line about request and response bodies goes back into CLAUDE.md before the change merges.

Governance considerations

Evals give QA a gate that keeps up with agent output. The pass-rate threshold is enforced as a merge check, runs are logged so results can be compared over time, and the team that owns the configuration change approves it.

How to measure it

  • Leading indicator: The eval pass rate over time, reported by the suite on every run, and how long a production incident takes to become a permanent eval.
  • Lagging indicator: Regressions caught in CI compared with regressions found in production derived from the incident tracker.