Loading

Always give Claude a way to verify its own work, whether tests, a build, or a screenshot diff. A session checks its own work and fixes its own mistakes before an engineer sees them.

The feedback loop should not be confused with a verifier subagent (Stage 3: Build). The feedback loop runs through the whole task as many times as the work requires. The verifier subagent, on the other hand, is one way to package the final check by running a fresh context window once the session believes the work is done. This way the verdict is not colored by the assumptions that produced the code.

What changes

TraditionalAI-native
The signal that code works arrives late. CI minutes later, a tester days later, production weeks later. With an agent producing the code, a late signal means a person has to check all of its output, and that person becomes the bottleneck.The session is given a way to check its own work before a person sees it. Run the tests, run the build, take the screenshot. Claude iterates until the check passes, so what reaches the engineer has already passed it. Setting the loop up falls to the engineer running the session, and the steps below are written for them.

Getting started

  • Prerequisites: None.
  • Infrastructure: A test suite and a build that run locally with one command each. For the UI work, a way for Claude to see the result is crucial, either a browser tool or a screenshot utility wired in via MCP.

How to execute it

  1. If checking the work today takes a sequence of commands and some environment knowledge, wrap it in a single target such as make test or npm test that exits non-zero on failure.
  2. In the CLAUDE.md's Commands section, list each command with an example of a healthy output.
  3. State a target and make it quantifiable so Claude can check the work without asking you, for example: "All tests in test_status.py pass," "the screenshot matches the attached mock," or "the endpoint returns 200 with the new field."
  4. For bug fixes, write the failing test first. Ask Claude to reproduce the bug as a test, run it, and confirm it fails for the reason you expect. Commit that test. Only then ask Claude to make it pass without editing the test, with the test-file hook from the final step enforcing the restriction. A test that existed before the fix, and that the agent couldn't rewrite, is proof the bug is gone.
  5. For UI work, close the loop with a visual check. Give Claude a browser or screenshot tool, give it the mock, and let it iterate. Implement, screenshot, compare, and adjust. Two or three rounds is normal, and the result should improve with each one.
  6. Make verification part of "done." The instruction lives in CLAUDE.md: "Run the tests before reporting a task complete, and show the output."
  7. Finally, the loop itself needs protecting, because an agent fixing code must not be able to weaken the check on that code. A hook that blocks edits to test files during a fix task does this. The alternative is to check the diff in review and reject any change that touches a test.

What it looks like

CLAUDE.md verification block:

markdown
## Verifying your work

- Build: make build (must finish with "Build succeeded")
- Test: make test (all green; never skip or delete a failing test)
- Lint: make lint (zero warnings)

Run all three before reporting any task complete, and paste the output.
If a test fails, fix the code, not the test.

Governance considerations

  • What is enforced: Verification before a task is reported done, and the block on the agent editing test files during a fix, both implemented as hooks where the organization wants them guaranteed.
  • What the evidence is: The literal output of make test, the build log, or the screenshot diff that Claude ran and pasted, so the evidence comes from the toolchain.
  • Where it is logged: In the session transcript, and in the PR's check run, where the reviewer and any later auditor can both see it. The OpenTelemetry export leaves out prompts, responses, and tool output by default. If the organization's observability stack needs that evidence too, review the content logging settings, which can capture sensitive data and truncate long output.
  • Who approves: The code owner reviewing the PR, who can concentrate on intent and risk because the mechanical evidence is already attached.

How to measure it

  • Leading indicator: First-pass CI success rate for agent-written changes, which the CI system already supports.
  • Lagging indicator: Review time per PR (from the PR metadata), which should fall once the tests catch what reviewers used to catch, and the change failure rate from an incident tracker.