Loading

The build phase used hooks as guardrails, allowing or blocking actions with no human involved (Stage 3: Build). A hook can also ask, pausing the action until the person running the session confirms it. When the approver is someone else, such as a release manager, the hook looks for their recorded approval and blocks until it exists.

The play sits in Stage 5: Deploy because the release gate is the clearest case, but hooks are not deploy-specific: they run wherever Claude acts. For example, hooks can block edits to migrations and infra without a change ticket during Stage 3: Build, and stop the agent editing test files during a fix task in Stage 4: Test.

Getting started

  • Prerequisites: None.
  • Infrastructure: A written list of the approvals the change process requires.

How to execute it

  1. Engineering leadership, with change management and compliance, lists the human approval gates that must survive, such as change management sign-off, release authorization, and edits to protected paths.
  2. The platform engineer expresses each gate as a hook, a script that runs before Claude acts that can allow, ask, or block.
  3. Team hooks go in .claude/settings.json in Git, and non-negotiable hooks go in managed settings owned by the platform or IT admin, where individual engineers cannot switch them off.
  4. A block should explain itself, so when a hook stops an action, the reason and the route to approval appear in Claude's output.

What it looks like

This example is an insurer's customer portal, released to dev, staging, and production. Deployment runs through MCP tools, one server per environment, and each server has a release tool.

The entry below is a standalone example in the project's .claude/settings.json. Its matcher catches release on every server. The empty args list makes Claude Code run the script directly instead of through a shell. With onFailure set to block, Claude Code blocks the release if the script can't start or times out:

json
{
  "hooks": {
    "PreToolUse": [
      {
        "matcher": "^mcp__.*__release$",
        "hooks": [
          { "type": "command",
            "command": "${CLAUDE_PROJECT_DIR}/.claude/hooks/release-gate.sh",
            "args": [],
            "onFailure": "block" }
        ]
      }
    ]
  }
}

onFailure needs Claude Code 2.1.295 or later. On Windows outside WSL, this script can't start, so every release is blocked.

Save the gate itself as .claude/hooks/release-gate.sh and make it executable with chmod +x:

bash
#!/bin/bash
# Release gate. dev: allow. staging: ask. production: an approved change ticket for this version, or block.
jq=/usr/bin/jq   # absolute path, so a jq earlier on PATH is never used
fail() {   # exit code 2 blocks the call
  echo "Release gate: jq failed, so this release is blocked. Tell the platform team." >&2
  exit 2
}
input=$(cat)
tool=$("$jq" -r '.tool_name' <<<"$input") || fail
version=$("$jq" -r '.tool_input.version' <<<"$input") || fail
ticket=$("$jq" -r '.tool_input.ticket // empty' <<<"$input") || fail

decide() {   # decide <allow|ask|deny> <reason>
  "$jq" -n --arg decision "$1" --arg reason "$2" '{hookSpecificOutput: {
    hookEventName: "PreToolUse",
    permissionDecision: $decision,
    permissionDecisionReason: $reason}}' || fail
  exit 0
}

case "$tool" in
  mcp__deploy-dev__release)
    decide allow "dev needs no approval" ;;
  mcp__deploy-staging__release)
    [ "$GITHUB_REF" = "refs/heads/main" ] && decide allow "pipeline release from main"
    decide ask "This ships $version to staging. Approve only if you own this release." ;;
  mcp__deploy-prod__release)
    route="Open a change ticket at https://change.example.com/new for version $version, \
wait for the release manager to approve it, then call release again with that ticket number."
    [[ "$ticket" =~ ^CHG-[0-9]+$ && "$version" =~ ^[0-9a-f]{7,40}$ ]] ||
      decide deny "Production needs an approved change ticket. $route"
    if approver=$(/usr/local/bin/change-ticket show --ticket "$ticket" --format json |
        "$jq" -er --arg v "$version" 'select(.state == "approved" and .version == $v) | .approver' 2>/dev/null); then
      decide allow "$ticket approved by $approver"
    fi
    decide deny "$ticket is not approved for version $version. $route" ;;
  *)
    decide deny "No release rule for $tool. Add one to release-gate.sh first." ;;
esac

In the script, version and ticket are the inputs Claude passes to the release tool. change-ticket stands for your change system's own command-line tool. The gate depends on the agent having no way to write to the records it reads.

In a non-interactive run nobody can answer an ask, so Claude Code denies the call. That is why the gate allows staging from the pipeline on main, where the approved merge is the approval.

The gate has three limits:

  • An engineer could set GITHUB_REF by hand in their own session, although doing that skips only the prompt they would have answered themselves.
  • The script tells the environments apart by server name, and a server's name is a label chosen by whoever adds the server. The managed settings below allow any server whose URL matches https://deploy.example.com/*, whatever its name, so a server named deploy-dev could point at production. Have the production deployment server also check the change ticket.
  • The script runs with the environment of the session that starts it, so an engineer who changes that environment can still change its answer, even to allow a production release. It calls jq by absolute path. If jq is missing or exits with an error, the script blocks the call.

The reason on an ask is shown to the person. The reason on a deny is shown to Claude, so the block message names the route to approval for Claude to pass on. The staging result comes first, then production with no ticket:

json
{
  "hookSpecificOutput": {
    "hookEventName": "PreToolUse",
    "permissionDecision": "ask",
    "permissionDecisionReason": "This ships 4f2c9e1 to staging. Approve only if you own this release."
  }
}
json
{
  "hookSpecificOutput": {
    "hookEventName": "PreToolUse",
    "permissionDecision": "deny",
    "permissionDecisionReason": "Production needs an approved change ticket. Open a change ticket at https://change.example.com/new for version 4f2c9e1, wait for the release manager to approve it, then call release again with that ticket number."
  }
}

Governance considerations

Hooks are the approval gates. An engineer's own settings can't switch off a gate in managed settings, though the limits above and the delivery limits in the next section still apply. A gate in the project's .claude/settings.json is one an engineer can switch off, for example with disableAllHooks in their local settings. Once OpenTelemetry events are exported, Claude Code can log allow and block decisions with a timestamp, though older builds leave no record when a managed hook refuses a direct tool call. The gate also defines what counts as approval, whether that's an approved change ticket or the release manager's sign-off.

Managed settings for a regulated enterprise

Managed settings for a regulated enterprise, deployed by the platform team via mobile device management (MDM) or the admin console. An engineer's own settings files, project files, and --settings values can't override a value set here. How the settings are delivered matters too, and the end of this section covers it. Claude Code normally adds entries from an engineer's own settings to a managed list. The sample also sets the keys that stop those entries from widening the managed permission rules, network domains, readable paths, and MCP server list. See below:

json
{
  "permissions": {
    "deny": [
      "Read(.env*)", "Read(./secrets/**)",
      "WebFetch", "Bash(curl *)", "Bash(wget *)"
    ],
    "allow": [
      "Bash(git *)", "Bash(make build)",
      "Bash(make test)", "Bash(make lint)"
    ],
    "disableBypassPermissionsMode": "disable"
  },
  "allowManagedPermissionRulesOnly": true,
  "disableAutoMode": "disable",
  "sandbox": {
    "enabled": true,
    "failIfUnavailable": true,
    "allowUnsandboxedCommands": false,
    "autoAllowBashIfSandboxed": false,
    "enableWeakerNestedSandbox": false,
    "enableWeakerNetworkIsolation": false,
    "allowAppleEvents": false,
    "allowNestedUserNamespaces": false,
    "network": {
      "allowedDomains": ["git.internal.example.com", "registry.npmjs.org"],
      "allowManagedDomainsOnly": true,
      "allowAllUnixSockets": false,
      "allowLocalBinding": false
    },
    "filesystem": { "allowManagedReadPathsOnly": true },
    "credentials": {
      "files": [
        { "path": "~/.ssh", "mode": "deny" },
        { "path": "~/.aws/credentials", "mode": "deny" }
      ],
      "envVars": [ { "name": "GITHUB_TOKEN", "mode": "deny" } ]
    }
  },
  "allowManagedHooksOnly": true,
  "hooks": {
    "PreToolUse": [
      {
        "matcher": "^mcp__.*__release$",
        "hooks": [
          { "type": "command",
            "command": "/opt/example-corp/claude-hooks/release-gate.sh",
            "args": [],
            "onFailure": "block" }
        ]
      }
    ]
  },
  "disableSideloadFlags": true,
  "strictPluginOnlyCustomization": ["skills", "agents"],
  "allowManagedMcpServersOnly": true,
  "allowedMcpServers": [
    { "serverUrl": "https://deploy.example.com/*" }
  ],
  "strictKnownMarketplaces": [
    { "source": "github", "repo": "example-corp/approved-plugins" }
  ],
  "syncClaudeAiPlugins": false,
  "requiredMinimumVersion": "2.1.309"
}

What the settings do, in control terms:

Permissions:

  • permissions.deny stops Claude's file tools, and by default sandboxed commands, from reading the project's .env files and its ./secrets folder. It also blocks the WebFetch tool and the usual curl and wget commands.
  • permissions.allow lets the listed git and make commands run without a prompt.
  • allowManagedPermissionRulesOnly makes managed settings the only settings source of permission rules. Claude Code ignores the allow, ask, and deny rules in an engineer's or a project's settings, and it ignores --allowedTools. --disallowedTools still applies, because it can only restrict.
  • disableBypassPermissionsMode stops anyone from entering bypassPermissions mode.
  • disableAutoMode removes auto mode from the Shift+Tab cycle. A session that would have started in auto mode starts in Manual mode (default) instead, whether --permission-mode auto, a settings file, or the built-in default chose it. So under this policy, auto mode isn't available in the plan mode play from Stage 3: Build, and approving a plan offers auto-accept edits instead.

Sandbox:

  • sandbox covers what permissions cannot. A tool-level deny on WebFetch doesn't stop a shell command reaching the network. Inside the sandbox a shell command has no direct route out, and each connection is checked against allowedDomains.
  • allowManagedDomainsOnly closes a gap in that list. On its own, allowedDomains only skips the approval prompt for the hosts on it, so an engineer could still approve another host or add one in their own settings. With allowManagedDomainsOnly set, only the managed list counts, and any other host is refused without a prompt.
  • failIfUnavailable and allowUnsandboxedCommands turn the sandbox into a precondition. On an engineer's machine, Claude Code refuses to start when the platform is unsupported or a sandbox dependency is missing, and refuses each sandboxed command if the sandbox fails later. A command that fails inside the sandbox can't be retried outside it.
  • autoAllowBashIfSandboxed set to false sends sandboxed commands through the regular permission flow, so the allow rules and the permission mode decide whether Claude Code asks before it runs a command. The sample sets it because its default differs between Claude Code versions, and because a repository's settings could otherwise change it.
  • The sandbox has limits. It covers only the shell commands Claude runs. Hooks and local MCP servers run outside it, so the hook and MCP settings below restrict them.
  • An engineer can still type a command at the ! prompt and run it outside the sandbox, with the same access they have in any terminal outside Claude Code.
  • The sandboxing docs list the keys that an engineer's own settings could turn on to weaken the sandbox, such as sandbox.network.allowAllUnixSockets. The sample sets each of them to false, so an engineer's own settings can't turn any of them on.
  • Most of the other settings that loosen the sandbox have no managed-only lock, so an engineer's own settings can still change them. For example, sandbox.excludedCommands runs commands outside the sandbox, and sandbox.filesystem.allowWrite lets sandboxed commands write to more paths.
  • credentials covers credential files the deny rules don't name. By default the sandbox also keeps sandboxed commands away from the paths in Read deny rules. But the sample's deny rules name only .env files and ./secrets, and by default a sandboxed command can read most of the machine, ~/.ssh and ~/.aws/credentials included. This block denies those reads and strips the listed secrets from the environment of sandboxed commands.
  • allowManagedReadPathsOnly stops an allowRead entry in an engineer's own settings from reopening the denied paths.

Hooks:

  • allowManagedHooksOnly means only hooks defined in managed settings run, along with Agent SDK hooks and hooks from plugins the managed settings force-enable.
  • Hooks in user, project, and local settings don't run under allowManagedHooksOnly. So the standalone .claude/settings.json example above and the team hooks from step 3 don't run. Nor do the api-policy.sh hook from Stage 3: Build and the test-file and verification hooks from Stage 4: Test, while they sit in a repo's settings.
  • The sample's own hooks block defines this play's approval gate, so the gate stays enforced. The entry names the script by absolute path, in a folder only an administrator can write to. A path under ${CLAUDE_PROJECT_DIR} would point at the engineer's own checkout, where they could edit the script to allow every call.
  • Settings delivered from the admin console can carry that hooks entry, but not the script file itself, so MDM installs the script on each machine.
  • With onFailure set to block, Claude Code blocks the call when the script can't start, times out, or exits with an unexpected code.

Plugins:

  • strictKnownMarketplaces, disableSideloadFlags, strictPluginOnlyCustomization, and syncClaudeAiPlugins control where skills, agents, and plugins come from.
  • The marketplace allowlist, strictKnownMarketplaces, controls which plugins can be installed. It doesn't register anything. To put a plugin on every machine, and to keep its hooks running under allowManagedHooksOnly, the managed file also needs extraKnownMarketplaces, which registers the marketplace on each machine, and enabledPlugins, which names the plugins to install and enable from it.
  • At startup, disableSideloadFlags rejects the flags that would sideload a plugin, agent, or MCP config for a single run.
  • strictPluginOnlyCustomization blocks the skills and agents kept in a home directory or in a repo's .claude/ folder, which neither the marketplace allowlist nor the sideload block covers. Claude Code still loads bundled skills, built-in agents, and skills and agents from the managed policy directory or from plugins, except skills-directory plugins. So strictPluginOnlyCustomization rules out the skills and subagents checked into a repo in Stage 3: Build, and under this policy teams share them through a plugin in the approved marketplace.
  • strictPluginOnlyCustomization also stops custom slash commands from loading from a repo's or an engineer's .claude/commands/ or .claude/skills/ folder. The commands in Stage 2: Design and the PR review play in Stage 5: Deploy are among them, if they're kept there.
  • Setting syncClaudeAiPlugins to false stops Claude Code from downloading and loading the plugins enabled for an engineer's claude.ai account.

MCP:

  • allowedMcpServers and allowManagedMcpServersOnly together give the platform team an allowlist for the MCP servers that engineers, projects, and plugins add.
  • The list names the approved servers by URL, here the deployment servers. Because every entry is a URL, local servers that run as a command on the engineer's machine are blocked.
  • allowManagedMcpServersOnly makes that managed list the only allowlist that applies. It restricts nothing on its own. If the managed settings don't also set allowedMcpServers, every server that passes the denylist loads.
  • A server listed in a .mcp.json file loads only if it matches the list, and claude mcp add refuses one that doesn't. Servers built into Claude Code, such as Claude in Chrome, skip the allowlist, and a deniedMcpServers entry blocks a built-in server.

Version:

  • With requiredMinimumVersion set, Claude Code refuses to start on a version below the floor, which keeps out older builds that lack some of these settings or enforce them less completely. The key itself arrived in a build from early June 2026, and it works only on that build and later ones.
  • Later releases have fixed further gaps in how these settings are enforced, so raise the floor as the organization approves newer builds. Newer versions still start. To keep engineers on versions the organization has assessed, also set requiredMaximumVersion.

Treat the example as a starting point to customize to your own environment. Each deny rule removes some capability, and the right balance depends on the data classification of the repo. The settings reference documents all keys, including the managed-only ones.

Settings delivered from the admin console are a client-side control that an engineer can get around on a device the organization doesn't manage. They are also bypassed when Claude Code is set to use a third-party provider such as Amazon Bedrock or Google Cloud's Agent Platform. Claude Code can apply its local cache of console settings at startup, so an engineer's edit to that cache can apply until the next successful fetch. The security considerations for admin console delivery list each case. For stronger enforcement, deliver the file through MDM to enrolled devices.

By default Claude Code uses only the first managed source that delivers a policy key, and it checks the admin console first. So if the admin console sets even one policy key, Claude Code ignores the MDM copy without a warning, except for the keys read from every source.

How to measure it

For the hooks themselves:

  • Leading indicator: Time spent waiting on each approval gate. Once OpenTelemetry events are exported, which takes CLAUDE_CODE_ENABLE_TELEMETRY and OTEL_LOGS_EXPORTER, a permission decision event records a timestamp, an allow or block verdict, and whether a hook made the decision. Builds released before mid-November 2026, the sample's floor among them, leave no such record when a managed hook refuses a direct tool call.
  • Lagging indicator: Gate violations reaching production before and after hooks, from the incident tracker.