Loading

What changes and where to start

Lesson 13 min

Organizations have started using AI to write code at a speed unthinkable one year ago, yet the processes around the code haven't changed at the same pace.

The software development lifecycle (SDLC) is the process that takes software from idea to production. Most organizations run some version of the same six stages, covering planning, design, building, testing, deploying, and maintaining software.

The shifts

The table below highlights the ends of the spectrum between traditional SDLC and AI-native SDLC, supported by Claude. Most organizations sit somewhere between the two columns.

StageTraditional SDLCAI-native SDLC
PlanRequirements gathered by committee, distilled through workshops and sign-offs, written up by handClaude synthesizes pain points straight from the sources and captures them within intent.md, which is human readable and machine actionable
DesignSpec written by analysts, parsed by designersRequirements and design compressed into one working session with an agent, guided by standards encoded as skills, versioned in Git
BuildTests and code are handwritten, and documentation is written after the main development happensTests and code are generated by AI, and institutional knowledge is maintained as versioned machine-readable CLAUDE.md files and skills
TestQA gates at stage boundariesContinuous evals woven through implementation
DeployHumans review every line of code, and governance occurs in review cycles, often inconsistentlyLayers of agentic review with human review reserved for regulated and critical code. Governance is enforced as the AI acts, with hooks as approval gates
MaintainHumans watch production for bugsAgents monitor live deployments. Any breached control band is diagnosed and written back into the loop as a new intent.md

Humans remain accountable for every decision that requires judgment.

How the plays work

The plays are the core of the playbook and are grouped into six non-linear stages (Plan, Design, Build, Test, Deploy, Maintain), which together cover the complete lifecycle.

Each play covers:

  • What changes
  • Getting started
  • Concrete steps for implementation
  • Governance considerations
  • How you measure whether it worked

Each play names its dependencies under "Prerequisites," which the dependency graph further illustrates.

The play dependency graph. Plays in the top row have no prerequisites; a solid arrow points to the plays that build on it, a dotted arrow means it helps but is not required.

Pick your first play

The plays are modular, and organizations may choose to prioritize transforming different stages at different times based on their unique needs.

The six plays in the top row of the graph above have no prerequisites:

  • Plan: Capture as intent.md
  • Build: Claude Code plan mode as the default starting point
  • Build: The CLAUDE.md
  • Build: Skills as institutional knowledge
  • Test: Give Claude a feedback loop
  • Deploy: Hooks as approval gates