Loading

Parallel sessions and subagents

Lesson 74 min

One engineer can drive several streams of work at once.

A parallel session is another full Claude Code instance, working a separate task in its own Git worktree. Each session has its own conversation and context window. Claude can message another session, for example when a change affects that session's work. A message carries only the text Claude writes, not the conversation history or files.

A subagent runs inside a single session as a scoped helper with its own context window and tool limits and suits jobs that recur in multiple tasks, such as verifying the app runs as expected.

Parallel sessions raise the number of tasks an engineer can have in flight, while subagents keep each session focused on its own task. The engineer's job is steering and reviewing all of them.

What changes

TraditionalAI-native
One engineer works one task at a time and spends a significant portion of their day/week on builds, tests, and reviews. Switching between tasks while waiting is possible, but the context switch is tiring enough that few people choose to.One engineer runs several Claude sessions at once, each in its own worktree on its own task. Repeated jobs become subagents with their own context and tool limits. The engineer's job shifts to orchestrating and, eventually, to building and monitoring loops.

Getting started

  • Prerequisites: The CLAUDE.md, since all sessions read the file. The feedback loop (Stage 4: Test) also helps here, because less supervision from the engineer is needed when a session can verify its own work.
  • Infrastructure: A Git repository, since isolation comes from worktrees, and permission settings tuned so sessions are not waiting on approval prompts for commands the organization considers safe.

How to execute it

  1. The engineer splits the work into tasks that touch different files, using the plan from the plan mode play (Stage 3: Build) to see where the work is independent. Tasks that share files run in a single session, one after another.
  2. Each parallel task gets its own worktree, for example claude --worktree feature-auth in one terminal and claude --worktree fix-rate-limit in another. A worktree is a separate checkout on its own branch, which stops sessions colliding on files.
  3. Two or three sessions is a sensible starting point. The practical ceiling is how many streams one person can review properly, so add sessions only while review is keeping up.
  4. Turn repeated jobs into subagents, as defined in Markdown files in .claude/agents/, each with a name, a description of when to use it, and the tools it may touch. Examples include a code simplifier that strips needless complexity after the main agent finishes, a verifier that runs the app and checks behavior, and a researcher that explores the codebase and reports back without flooding the main context. Check the definitions into Git so the whole team shares them.

What it looks like

.claude/agents/verifier.md:

markdown
---

name: verifier
description: Runs the app and checks the change works before the session reports done
tools: Bash, Read

---
Start the app with make run. Exercise the changed behavior and the two
nearest neighboring flows. Report what you ran, what you saw, and any
behavior that does not match plan.md. Do not fix anything; report only.

Governance considerations

More sessions means more output, so the controls have to come from configuration in the repo. Hooks and permission settings there apply to all sessions, and what a session does is logged and attributed to the engineer who ran it.

How to measure it

  • Leading indicator: Concurrent sessions per engineer while review quality holds, counted from the OpenTelemetry export, and the share of the day spent steering rather than waiting.
  • Lagging indicator: Changes merged per engineer per week read alongside the rework rate as determined per the PR history.