Loading

Claude Code plan mode as the default starting point

Lesson 46 min

Engineers start Claude Code sessions in plan mode, give Claude the approved spec.md from Stage 2: Design, and let it interview them, iterating on the plan until they are happy with it.

What changes

TraditionalAI-native
An engineer reads the design and starts writing code. How the change will be made, down to which files and which tests, stays in the engineer's head or at best in a ticket comment. Nobody else can review it. The first thing a reviewer sees is the finished diff, and by then rework is slow.Work starts with a written plan that Claude produces in plan mode, where it can read the codebase without changing anything. The engineer corrects the plan before code is written, and the approved version is committed as plan.md for later stages to check against.

Getting started

  • Prerequisites: The intent artifact (intent.md or spec.md) if one exists, and the CLAUDE.md file helps.
  • Infrastructure: Claude Code with access to the repository.

How to execute it

  1. The engineer starts the session in plan mode with Claude.
  2. The engineer gives Claude the intent.md and the spec.md and asks for an implementation plan that names the files that change, the order of the work, and the tests that prove it.
  3. Interrogate the plan by asking what the change could break, which step is most risky, and what other options Claude chose not to do.
  4. Iterate until an engineer who has never seen the conversation could implement the change from the plan alone.
  5. Commit the approved plan as plan.md. The plan joins the audit trail, and the PR review play (Stage 5: Deploy) checks the eventual diff against it.
  6. Accept the plan and let Claude implement. With a solid plan, the implementation is often a single pass.
  7. When implementation departs from the plan, update plan.md in the same commit. Consider using a hook to enforce synchronization between the two.

What it looks like

The plan below is for a change at an insurer: a panel in the customer portal that shows the status of a claim. The panel calls the portal's backend, claims-api, which reads from claims-core, an older internal system.

plan.md:

markdown
# Plan: claims status self-service (from intent.md and spec.md)

## Files that change

portal/src/claims/StatusPanel.tsx (new), claims-api/routes/status.py, claims-api/tests/test_status.py

## Order of work

1. Add the status endpoint behind existing auth (R1, R2, R3).
2. Panel against the endpoint, with the 60-second cache (R1, R4).
3. Wire into the portal nav.

## Risks

The claims-core API rate-limits at 50 rps; the panel must cache (spec concern 3).

## Proof

test_status.py covers the four claim states (R2) and fails on any extra field (R3); screenshot matches the approved mock.

R1 to R4 are the numbered requirements in spec.md, and concern 3 is a risk that spec.md flagged. Because the plan cites them, a reviewer can check the plan against the spec line by line.

Governance considerations

Design review happens before any code is generated, when changing course is still a matter of editing a document. Plan mode enforces this itself, since Claude cannot edit files until the engineer accepts the plan. The plan and its revisions are logged along with who accepted it. Routine changes are approved by the engineer, and anything the organization classes as higher risk goes to a tech lead or architect.

How to measure it

  • Leading indicator: Share of changes that merge from the first implementation pass, and time from plan approval to merged PR with the required data within the PR metadata.
  • Lagging indicator: Rework cycles per change, again from the PR metadata, and how often the merged diff still matches the committed plan.md.

Claude Code in auto mode

Claude Code can also run in auto mode, where the engineer iterates on and approves the plan, and Claude then applies each change without a per-edit prompt. As the guardrails from the later plays mature (a tuned CLAUDE.md, skills that encode policy, hooks that block unsafe actions, and a test suite Claude can run), auto mode becomes the default for routine work: a tight spec.md, a small blast radius, and code the tests already cover.

The shift is now away from the user watching the agent make the edits and reviewing actions, toward the review of artifacts after longer autonomous sessions. Auto mode further enables parallelism across individuals and the team when used with worktrees and is fundamental to running the SDLC autonomously and closing the loop as described in Stage 6: Maintain.

Legacy systems and the source of truth

Existing SDLC processes likely already track artifacts, just not in Markdown files. Work items may be in Jira, requirements in a tool with regulatory traceability built in, designs in Figma, and change approvals with a change board. Those systems are hard to displace because auditors and regulators already accept them and other teams depend on them, so the AI-native SDLC has to fit around what exists. For each artifact the process produces, one system should be named the source of truth and the others hold a copy or a link.

The below configurations can be set up to have one source of truth with the choice differing per artifact:

  • The repo as the source of truth. The Markdown artifacts are the authoritative record, and the legacy system references files within commits. This can be one of the cleanest configurations for engineering-led organizations as all records live in one tool with one timestamp authority.
  • The legacy system is the truth. Jira, ServiceNow, or the requirements tool holds the authoritative record, and the Markdown artifacts are working copies. Claude reads the record at the start of the session and writes the outcome back through a Model Context Protocol (MCP) connector in the same session that produced the spec or the plan.
  • Linkage as the minimum bar. All artifacts note the record ID, and all legacy records contain the commit SHA of the Markdown file. The linkage option is a good place to start when transitioning to the AI-native SDLC as there are two sources of truth.

Both the legacy system and the AI-native Markdown-first system can coexist so long as there is a link between the two or one is declared the source of truth.