Loading

Once the product owner approves the intent.md, Claude takes it and produces a requirements and design spec. This is guided by the organization's skills for brand, security, compliance, and UX.

The product owner reviews that spec, but doesn't write it. The goal of this process is to create a spec the engineering team can plan against, with flagged areas of concern.

Front-end work is the clearest example. Once the intent.md is accepted, the product owner mocks the design up in Claude Design (beta) from the intent.md, iterates on the mock, and then exports it to Claude Code to build.

What changes

TraditionalAI-native
Requirements and design are separate phases run by separate teams. Analysts formalize the idea into requirements, and designers then parse those back into a design. The separation exists for accountability, but it is slow and lossy.Both phases happen in a single prompted session. Claude takes intent.md and produces a requirements and design spec, constrained by the organization's skills, with areas of concern flagged.

Getting started

  • Prerequisites: Write an intent.md file, with brand, security, compliance, and UX policies written as skills.
  • Infrastructure: A product owner with Claude access. No engineering skill is required.

How to execute it

  1. The product owner opens a session with the organization's skills available and attaches the intent.md.
  2. The product owner's prompt points at the intent, names the constraints, and demands flagged concerns. Run it by hand at first, then codify it as an organization-level slash command. From there make the acceptance of intent.md in the intent home the trigger, with a non-interactive job that fires on the merge, runs the pass with the organization's skills loaded, and commits spec.md as a pull request (the CI/CD play in Stage 5: Deploy covers the plumbing). From that point the product owner's first involvement is the review.
  3. The same product owner reviews the spec against the idea. Does the spec solve the stated problem, and are the open questions from intent.md answered or carried forward?
  4. Work through the flagged concerns first as they are the points an analyst would have escalated. The product owner resolves each one with its policy owner before engineering sees the spec.
  5. Commit spec.md alongside intent.md. The file pair records what was asked for and what was decided.
  6. The product owner decides whether the spec and intent progress to build, consulting a technical lead for anything the organization classes as higher risk. A human teammate always makes this call, and accepting the spec is what starts the plan mode play in Stage 3: Build.

What it looks like

The prompt:

Read the attached intent.md and produce a requirements and design spec for integrating it into our existing codebase. Apply the skills available to you so the plan conforms to our brand guidelines, security policies and UX standards. Document the spec fully as spec.md, ready to hand to the engineering team. Describe clearly any areas of concern, especially where you cannot satisfy contradicting policies.

The intent.md behind this example comes from an insurer that wants customers to see the status of a claim in its portal. In it, claims-api is the portal's backend and claims-core is the older internal system that holds the claims. The prompt above turns it into this spec.md:

markdown
# Spec: claims status self-service
From: intent.md (J. Ortiz, claims operations). Status: ready for product owner review.
Skills applied: secure-api-review, brand-voice, portal-ux.

## Requirements
- R1. A signed-in customer sees status, next step and expected date for each open claim.
- R2. Status is one of four states: received, in review, approved, paid.
- R3. The response carries those three fields and nothing else.
- R4. What the customer sees is at most 60 seconds old.

## Design
- New endpoint GET /claims/{id}/status in claims-api, behind the gateway JWT.
- claims-api reads the claim from claims-core. The portal never calls claims-core.
- New StatusPanel on the portal claims page. It caches each answer for 60 seconds.

## How each constraint in the intent is met
| Constraint | Met by |
| :---- | :---- |
| No new PII in the portal session | R3. None of the three fields is tagged pii in the schema. |
| Existing authentication only | The gateway JWT. No new login, token or role. |

## Open questions from the intent
- Do third-party loss adjusters need access too? Not answered. Carried forward as concern 1.

## Areas of concern
1. Loss adjusters have no portal account. Giving them access breaks "existing
   authentication only", so they are left out of this spec. Owner: security.
2. The portal-ux skill says every status shows a date. The brand-voice skill says
   never to state a payment date as a commitment. I cannot satisfy both as written.
   Proposed label: "Estimated date". Owner: compliance.
3. claims-core allows 50 requests a second. The 60-second cache should keep the
   portal under that, but nobody has load tested it. Owner: claims-core team.

The requirements are numbered so the plan and the review can cite them. Concern 2 sets two skills against each other, the kind of clash the prompt tells Claude to flag.

Governance considerations

Instead of policy conflicts being discovered in a review weeks later, the live policy is read and applied while the spec is written. The organization's skills are applied as constraints on the spec. The spec, the prompt that produced it, and the skill versions in force are all logged in version control. The product owner signs off on the spec, and routes flagged concerns to the named policy owners.

How to measure it

  • Leading indicator: Elapsed time between the intent.md commit and the spec.md commit for the same change (two Git timestamps), compared with the old requirements-plus-design cycle.
  • Lagging indicator: Requirements rework after build starts. Count spec.md commits dated after the first plan.md commit for the same change. Git log will give this directly.