Loading

Skills as institutional knowledge

Lesson 65 min

Skills are how an organization makes its institutional knowledge operational. The instructions are explicit, version controlled, applied broadly, and updated centrally when policy changes. The rule of thumb: write a skill for institutional knowledge that must be applied consistently; don't write a skill for components that belong in CLAUDE.md or a prompt.

Getting started

  • Prerequisites: None required. Having a CLAUDE.md helps, because it keeps the agent's working knowledge in the repo, but a skill does not depend on it.
  • Infrastructure: One policy with a named owner and a written source of truth.

How to execute it

  1. Pick one piece of knowledge that is enforced inconsistently today. This could be a security standard, an API design convention, or a brand rule.
  2. Write it as a skill, a folder containing a SKILL.md whose frontmatter says when it triggers and whose body says what to do. An engineer writes it from the policy owner's source of truth, using Claude to help.
  3. Put the skill in the repo at .claude/skills/<name>/ so it ships with the code, or distribute it organization-wide through a plugin.
  4. Test that the skill triggers. Ask Claude to do the relevant task in different ways and confirm the skill loads each time.
  5. When the policy changes, change the skill and have the policy owner sign off on the change.
  6. Engineers get the new version when they pull the repo. For a plugin, release a new version and have an admin turn on auto-update. It is off by default for a marketplace you host.

What it looks like

.claude/skills/secure-api-review/SKILL.md:

markdown
---
name: secure-api-review
description: Apply the API security standard. Use whenever creating or
  modifying an external-facing endpoint, reviewing API code, or
  generating an OpenAPI spec.
---
# Secure API review
When you create or change an API endpoint:
1. Authentication: every endpoint requires the gateway JWT;
   no anonymous routes outside /health.
2. Input validation: validate request bodies against the OpenAPI
   schema and reject unknown fields.
3. Audit: every state-changing endpoint emits an audit event with
   actor, action, entity and timestamp.
4. Data classification: fields tagged pii in the schema must never
   appear in logs or error messages.
Run scripts/check-endpoints.sh and include its output in your summary.

Governance considerations

A skill is a control, though an advisory one. It makes Claude likely to apply the policy while the code is written, and nothing forces a session to comply with it. A policy that must always hold needs something deterministic behind the skill, such as a hook that blocks the action or a review pass that re-checks the policy at the PR. The skill makes violations rare and the hook makes them close to impossible. The hook catches a violation at the edit, and the same check on the pull request catches anything that reached the branch another way. Skill invocations are logged in session traces, and the policy owner reviews skill changes like code.

How to measure it

  • Leading indicator: Time from the policy owner approving a policy change to the updated skill merging, taken from the PR on the skill folder.
  • Lagging indicator: PR review findings that cite the policy, which should fall toward zero once the skill is applying the policy while the code is written. Where the findings don't fall toward zero, either the skill isn't triggering or its text has drifted from the official policy.

Hooks as build-time guardrails

A skill is an advisory control, while a hook is the deterministic layer behind it. Most of Claude's actions are file edits and shell commands during implementation, so the build phase is where hooks can end up firing most often.

Build-phase hooks can:

  • Block edits to protected paths such as generated classes or a frozen package
  • Run the formatter and linter after file edits so drift never accumulates
  • Keep credentials out of the diff
  • Back any skill whose policy has to hold without exception

A hook runs on each action that matches it, so build-phase hooks should be fast and scoped to the file that changed. Heavier checks such as the full test suite belong at the commit or the PR.

This is the hook behind rule 4 of the secure-api-review skill shown earlier on this page. The repo is an insurer's, and its endpoint files live in claims-api/routes/. After each edit to one of those files, the hook runs scripts/check-endpoints.sh, the script at the repo root that the skill already names. That script fails when a field tagged pii in the OpenAPI schema reaches a log call or a raised error.

The hook is registered in .claude/settings.json. The empty args list makes Claude Code run the script directly instead of through a shell:

json
{
  "hooks": {
    "PostToolUse": [
      {
        "matcher": "Edit|Write",
        "hooks": [
          { "type": "command",
            "command": "${CLAUDE_PROJECT_DIR}/.claude/hooks/api-policy.sh",
            "args": [] }
        ]
      }
    ]
  }
}

The hook needs jq. If jq is missing or fails, it tells Claude that the edit was not checked. Save the script as .claude/hooks/api-policy.sh and make it executable with chmod +x:

bash
#!/bin/bash
# Backs rule 4 of the secure-api-review skill with the same script the skill runs.
file=$(jq -er '.tool_input.file_path') || {
  echo "API policy hook: jq is missing or failed, so this edit was not checked." >&2
  exit 2
}
case "$file" in
  */claims-api/routes/*.py) ;;                   # an endpoint, in the repo or a worktree
  *) exit 0 ;;                                   # not an endpoint
esac
cd "${file%/claims-api/routes/*}" || exit 2      # the checkout that holds the file
if ! found=$("$CLAUDE_PROJECT_DIR"/scripts/check-endpoints.sh "${file#"$PWD"/}"); then
  echo "secure-api-review rule 4: a pii field reaches a log or an error message." >&2
  echo "$found" >&2
  exit 2
fi

A hook that runs after an edit cannot undo it, so exit code 2 puts the script's message in front of Claude, which can then fix the line. After an edit that logs a customer's name, this is the message Claude sees from the script:

text
secure-api-review rule 4: a pii field reaches a log or an error message.
claims-api/routes/status.py:10: policy_holder_name

An Edit|Write hook does not fire when a shell command rewrites the file. For that reason, the same script also runs as a required check on every pull request:

yaml
name: API policy
on: pull_request
jobs:
  check-endpoints:          # a required check in branch protection
    runs-on: ubuntu-latest
    steps:
      - uses: actions/checkout@v4
      - run: scripts/check-endpoints.sh claims-api/routes/*.py

A hook that asks a human for approval belongs with the gates in Stage 5: Deploy, because an approval prompt during the build puts a person back on the critical path of all the sessions running in parallel.